---
name: prospect-intake
description: >-
  Start a new prospect's intake, with or without their files in hand — a request naming a new prospect and attaching no documents is a normal starting point, because Step 1 searches the connected tools or asks the advisor to upload. Cleans and normalizes their account files (statements, exports, screenshots) into a consolidated view, then hands back a plain-English prospect summary, a detailed analyst handoff the full proposal gets built from, and a friendly "what to expect" memo, offered as an email draft on approval. Does not produce the proposal, recommend an allocation, or quote fees. Triggers on "prospect intake", "/prospect-intake", "new prospect intake", "clean up [prospect]'s statements", "process [prospect]'s files", "what to expect note for [prospect]" — and on how an advisor raises a new prospect before any file exists: "I met with a potential client/customer", "[name] is interested in becoming a client", "I have a new prospect", "how should I proceed with [name]".
---

# Prospect Intake

Turn the pile of statements a prospect hands over into something usable — a clean summary they can read, a clean handoff the analyst team can build a full proposal from, and a warm note that keeps the prospect engaged while that happens.

Handle client data the way @${CLAUDE_PLUGIN_ROOT}/partials/rules/client-data.md says.

This skill is the **intake step**, not the proposal itself. The full investment proposal (proposed allocation, expected outcomes, fees, transition plan) is built by the firm's analysts from the detailed handoff this skill produces — it is not generated here.

## Inputs

Required: the **prospect's name**. Their files are needed too — either found in a connected tool or uploaded — but a request that arrives without them is a normal starting point, not a reason to hold off: **Step 1: Find the Files** below is how they get found, and it is where this skill begins. Never invent holdings.

## Step 1: Find the Files

Ask the advisor a single question up front: *do you want me to look for [prospect]'s files in your connected tools, or would you rather upload them here?* Get the prospect's name either way — it's needed for both paths. Either way the prospect's files are confidential: read only the ones confirmed as theirs, and carry into the outputs only what those outputs need.

**A. Look in connected tools**

Check which systems are actually connected — the CRM (Redtail, Salesforce, Wealthbox), the firm's document store (for example @${CLAUDE_PLUGIN_ROOT}/partials/connectors/storage-examples.md), and email (for example @${CLAUDE_PLUGIN_ROOT}/partials/connectors/email-examples.md) — by looking for their tools the way the next paragraph says. Don't guess at a tool-name prefix, since real connector tool names use opaque prefixes.

**Look for the tools before you trust the registry.** Your own tools are the check that decides: a system whose tools are in your tool list, or come back from a `ToolSearch` by the system's own name, is connected and callable — use them. Where the session offers `ToolSearch`, a system's tools can be held back until it loads them, so search by name for every system above whose tools aren't already in your list; where it offers none, nothing is held back, and your tool list is every tool you have. `ListConnectors` can answer "No installed connectors found" even in a session with several live, working connectors, and in some clients it renders a user-facing card rather than returning data at all. So it explains a gap, it never establishes one, and an empty result means **unknown**, never "nothing is connected". When it does return entries, read `enabledInChat`, not `connected`: `connected: true` with `enabledInChat: false` is authenticated but switched off for this chat, so tell the advisor they can enable it here rather than reporting it as unconnected; a missing or `null` `connected` is unknown, not disconnected.

Search all connected systems **in parallel** — one system coming back empty doesn't block reading the others. The one exception is two CRMs. **If tools come back for more than one CRM**, both could hold this prospect's record and Step 5 writes to one of them, so follow the Ask-Once, Then Route Convention in its fixed order: **search one CRM for the prospect, then ask the advisor once which CRM is the book of record, then search and write to only that one.** Never search the second CRM before they answer, and never guess. A prospect not found in the first CRM is not a reason to search the second — a new prospect often isn't in either: ask then ("I didn't find [prospect] in Wealthbox — is Redtail where you keep prospects, or should this go into Wealthbox as a new contact?"). Before that first search, say which CRM you're looking in and that the book-of-record question comes as soon as it returns. The question comes when that first search returns, whatever it returned — a match, several candidates (they go in that same question), nothing at all, or an error you can't read — before any other call to either CRM. "It isn't in this one, so let me check the other" is exactly the search this rule forbids: which CRM holds the prospect is the advisor's to tell you, not yours to find out by searching. The document store and email aren't CRMs and are searched as usual. When they answer, offer to save the choice so they aren't asked again next intake — the offer opens the reply that takes their answer, before your first call to the CRM they named, even when their answer also hands you a different name to search: they paste *"For new prospects, treat [CRM] as the book of record. Don't ask me to choose again."* into **Settings → General → Instructions for Claude** — Claude can't write those settings, so never offer to save it yourself or say you have. If this pull is likely to take a moment (several systems connected), say so up front; that's a heads-up, not another "should I start?" gate — the upload-vs-search question above is the only required input before starting; the book-of-record question, when two CRMs are connected, comes during the search, not before it.

Show the advisor what matched (file names, email subjects, CRM record) before reading any of it — confirm which items are actually the prospect's files before pulling content from them. **Disambiguate first:** if a CRM search turns up more than one matching contact or opportunity, don't pull from or attach to any of them until the advisor confirms which one is correct — same privacy bar as a household match in other skills: never proceed on a name match alone.

If a meeting-intelligence tool (for example Zocks) is also connected, check it for a prior conversation with this prospect and pull whatever facts it already captured (goals, life details, account mentions). Reuse those instead of re-asking the advisor or the prospect for them, and cite them as coming from that conversation rather than treating them as missing in Step 2.

If no CRM, document store or email is connected, say so plainly and fall back to upload.

**B. Upload here**

Wait for the advisor to provide files — PDF/CSV/screenshot, or pasted text. Don't proceed on a promise of files to come; wait for them to actually arrive. Never invent holdings to fill a gap while waiting.

## Step 2: Clean the Files

**Dispatch one `claude-for-financial-advisors:statement-extract` subagent per file, all in a single message so the pile is read concurrently** — one `Agent(claude-for-financial-advisors:statement-extract)` call per file, in the same response, each in the foreground (`run_in_background: false`) so every record arrives as its call's result inside this turn. Each gets one file path and the prospect's name, and returns that file's accounts as a normalized record with data-quality flags and its inferred-vs-read marking already done. Reading a stack of statements one after another is the slowest part of this skill, and it gets slower the bigger the pile — which is exactly when the advisor is waiting longest. A file whose dispatch errors, is refused because the concurrent-subagent limit is reached, or hasn't come back by the time you would otherwise end your turn is yours to read inline, to the schema below — never end your turn with a file outstanding.

Consolidation stays with you: the subagents each see one file and cannot tell that an account in file 3 is the same account as one in file 7. Duplicate detection across the set, and the single consolidated view, are yours to assemble from their records.

The extraction schema each subagent works to, which is also what to do by hand if the subagent is unavailable — per account:
- Account type/registration (401(k), IRA, brokerage, etc.) and custodian/provider if shown
- Holdings: ticker/fund name, shares or units, current value, cost basis if present
- Fees visible on the statement
- Statement/export date
- Any restrictions noted (e.g., employer plan in-service withdrawal rules, vesting)

Normalize everything into one consolidated view across all files/accounts. Flag data-quality problems as you go rather than silently working around them:
- Illegible or partial scans
- Missing cost basis
- Stale statement dates
- Accounts that appear duplicated across files

Never fabricate a figure that isn't legible or present — mark it "— not shown on file provided," unless it's a fact the meeting-intelligence tool already captured in a prior conversation (Step 1), in which case use that instead of flagging it missing, always labelled as from that conversation (Step 3).

## Step 3: The Three Outputs

Write each as its own markdown file in the working folder, under these names — the prospect summary (A) as `prospect-summary.md`, the analyst handoff (B) as `analyst-handoff.md` and the what-to-expect memo (C) as `what-to-expect.md`. Never replace another prospect's or an earlier intake's files: if any of the three names is already there, add the first number free for all three before `.md` — `prospect-summary-2.md`, `analyst-handoff-2.md`, `what-to-expect-2.md`, then `-3` — and use the names as you wrote them from here on, compliance's files included (`prospect-summary-2-compliance-redraft.md`). Read each output's template in this skill's `templates/` folder before you write that output. The template is its skeleton: keep its section headings and line labels as written. Fill every field; where data wasn't shown on any file provided, mark it "— not shown on file provided" rather than leaving it blank silently.

**Inferred vs. Read applies to every figure in all three outputs**, not just the Analyst Handoff below — any number in the Prospect Summary or What-to-Expect memo that was computed, assumed, or taken from a prior conversation rather than read directly off a file needs the same flag.

### A. Prospect Summary
Template: `templates/prospect-summary-template.md`. Plain-English, prospect-facing. Sections:
1. **Accounts in Scope** — account types/registrations reviewed (no account numbers, no custodian internals beyond what's needed to identify the account type)
2. **Holdings Snapshot** — a high-level view of what's held, by account
3. **Total Assets Under Review** — the sum across all accounts

**No asset mix/allocation commentary, no fees, no performance or return claims** — this confirms "here's what we received and understood," nothing more.

### B. Analyst Handoff
Template: `templates/analyst-handoff-template.md`. Internal, for the firm's analyst team — this one stays internal (see Step 4). Sections:
1. **Per-Account Line Items** — the full consolidated detail from Step 2: account type/custodian, each holding with shares/units, value, cost basis, fees, statement date, restrictions
2. **Data Quality Flags** — illegible/partial scans, missing cost basis, stale statement dates, duplicate accounts across files, called out per account/line item
3. **Inferred vs. Read** — for every figure that required inference (e.g., computed from other numbers, assumed from context) rather than being read directly off a file, mark it as inferred; a figure from a prior conversation (Step 1) is marked as from that conversation; everything else is read-off-file by default

### C. What-to-Expect Memo
Template: `templates/what-to-expect-template.md`. Brief, friendly, prospect-facing. Sections:
1. **What We Received** — the files/accounts reviewed
2. **What Happens Next** — the full proposal is now being prepared from this intake
3. **Who You'll Hear From, and When** — ask the advisor for the actual next point of contact and timeline; never invent a turnaround time, a name, or promise a specific outcome. If the advisor hasn't given you these yet, ask before finalizing this section rather than leaving a guess in place.

## Step 4: Compliance

Run **/compliance** on outputs **A (Prospect Summary)** and **C (What-to-Expect Memo)** — both are prospect-facing and fall under the same marketing/antifraud rules as client communications.

**Finish the review before you hand anything back.** /compliance writes two files per document it reviews, named from the document's file — `prospect-summary-compliance-analysis.md` and `prospect-summary-compliance-redraft.md` for A, `what-to-expect-compliance-analysis.md` and `what-to-expect-compliance-redraft.md` for C. Until both exist for **both** A and C, the review has not happened yet and the intake is not done. A clean review still writes a redraft, so "nothing needed changing" is not a reason for the file to be missing. Nothing here runs in the background: if you are waiting on a scan, it has already come back and the remaining markup is yours to write.

**From here on, A and C mean the redrafts.** When you hand the documents back, list them for attaching, or offer to send them, name the redrafts, `prospect-summary-compliance-redraft.md` and `what-to-expect-compliance-redraft.md` — never the original draft. If you show the advisor a list of files, say which one goes to the prospect; an undifferentiated list with the original and the redraft side by side is how the pre-compliance draft gets sent by mistake.

**Output B (Analyst Handoff) stays internal and does not go through /compliance** — it's not prospect-facing.

## Step 5: CRM

If the advisor chose to upload in Step 1, first look for a CRM's tools the way Step 1A does and, where one is connected, search it for the prospect and confirm the match the same way, the book-of-record question included when there are two: that search and that contact are what this step means by Step 1's. After the three outputs are ready, show the advisor one summary of what you're about to do — attach A, B, and C to the existing contact/opportunity confirmed in Step 1, or create a new contact and attach them there — in the CRM Step 1 searched, which is the one the advisor named as book of record if more than one was connected — and get a single confirmation on that whole batch, not a separate approval per document. Where the CRM's tools can't attach a file, the summary proposes a note on that contact or opportunity instead, naming the three files and where they're saved, with none of B's line items in it; where they can't create a contact, the summary says so and the files are handed back. Only write after they say yes; never attach, create, or modify anything before that — the prospect isn't yet a client, and that includes editing a field on a contact you found in Step 1.

## Step 6: Email the What-to-Expect Memo

If email is connected (for example @${CLAUDE_PLUGIN_ROOT}/partials/connectors/email-examples.md), offer to send the compliance-reviewed version of C to the prospect: draft the message (subject and body) and show the advisor the full draft before anything goes out. Only send after they explicitly approve it — never send automatically, and never send the pre-compliance draft.

If email isn't connected, or the advisor would rather send it themselves, hand back C's compliance redraft (`what-to-expect-compliance-redraft.md`) instead — this step is optional, not required.

## Output

Hand back the files from Steps 3 and 4: A and C have been through /compliance and their redrafts are the versions for the prospect (Step 4), B stays internal, and the full proposal itself is a separate next step the analyst team builds from B.

Then ask the advisor whether they'd like the prospect-facing pieces (A and C) converted to .docx or .pdf — don't create either format unless they ask. B stays internal and markdown is fine for it either way.

## Out of Scope

- **No proposed allocation, fee schedule, or expected-outcomes modeling** — that's the full proposal the analysts build from this skill's handoff.
- **No transition/ACAT paperwork.**
- **No performance projections or return assumptions.**

## Important Notes

A summary; each rule is stated in the step it governs.

- Never fabricate holdings, values, or cost basis from illegible or partial files — mark it as not shown rather than estimating (Steps 2 and 3).
- Treat the prospect's files as confidential, whether pulled from a connected tool or uploaded (Step 1).
- The prospect isn't yet a client — don't create or modify any CRM record without the advisor's explicit go-ahead (see Step 5).
- Same rule for email: never send the Step 6 draft without the advisor's explicit approval. Claude drafts, the advisor decides.
