# [Prospect Name] — Analyst Handoff
**Prepared:** [date] · **Advisor:** [name] · **Internal use only — not for prospect distribution**

---

## 1. Per-Account Line Items

### Account: [account type/registration] — [custodian/provider, or "— not shown on file provided"]
**Statement/export date:** [date, or "— not shown on file provided"] · **Restrictions:** [e.g., in-service withdrawal rules, vesting — or "none noted"]

| Holding | Shares/Units | Value | Cost Basis | Fees |
|---|---|---|---|---|
| [ticker/fund name] | [qty, or "— not shown on file provided"] | [$, or "— not shown on file provided"] | [$, or "— not shown on file provided"] | [$, or "— not shown on file provided"] |

*(repeat this block per account)*

## 2. Data Quality Flags
| Account/Line Item | Flag | Note |
|---|---|---|
| [account or holding] | [illegible/partial scan · missing cost basis · stale statement date · duplicate account] | [detail] |

## 3. Inferred vs. Read
| Figure | Source |
|---|---|
| [account/holding/value] | [read off file — cite file] / [from [tool]'s record of the [date] conversation] / [inferred — explain how] |

---
*Internal document for the analyst team building the full proposal. Does not route through /compliance.*
