# [Prospect Name] — What We Reviewed
**Prepared:** [date] · **Advisor:** [name]

---

## 1. Accounts in Scope
| Account Type | Custodian/Provider | Statement Date |
|---|---|---|
| [e.g., Traditional IRA] | [name — or "— not shown on file provided"] | [date — or "— not shown on file provided"] |

## 2. Holdings Snapshot
| Account | Holdings |
|---|---|
| [account label] | [tickers/fund names — or "— not shown on file provided"] |

## 3. Total Assets Under Review
**Total across all accounts:** $[X] — or "— not shown on file provided" if any account's value couldn't be read.

---
*This confirms what was received and reviewed. It is not an investment proposal, allocation recommendation, fee quote, or performance projection — those come separately once the full proposal is built.*
