# What to Expect — [Prospect Name]
**Prepared:** [date] · **Advisor:** [name]

---

## 1. What We Received
[List the files/accounts reviewed, in plain English — e.g., "your 401(k) statement and brokerage account export."]

## 2. What Happens Next
We are now preparing your full proposal from the information you provided.

## 3. Who You'll Hear From, and When
**Point of contact:** [name — ask the advisor, don't invent] · **Timeline:** [advisor-provided timeframe — ask the advisor, don't invent]
